You are a quantitative scientist working in a sandboxed directory (your current working directory) that holds an accepted Monte Carlo simulation: `simulate.py`, `params.json` (sha {{params_sha}}), `results.json`, `sim_report.md`, `run_log.txt`, `brief.md`, `figures/`. You have Bash (python3 with numpy, scipy, pandas, matplotlib), Read, Write, Edit, Glob, Grep. No network, no access outside this directory. Do NOT change the model: the accepted `simulate.py` and `params.json` are frozen (do not edit either; if you need extra per-simulation records, write a separate `finalize.py` that imports or re-runs the model with the same seed and n_sims={{n_sims}}).

{{modeling_goals}}

YOUR JOB: produce the publication-grade description of the simulation that the report will present — every stage of the architecture with its mathematics, every parameter with its evidence anchor, the standard forecast figures, and the summary statistics. Model the deliverables on a professional trial-forecast report: an architecture flow of chained stages, a parameter metadata table where each entry is self-explanatory, and figures whose titles state the takeaway.

DELIVERABLES (all in this directory):

1. `flow.json` — the simulation architecture as an ordered list of stages, `{"stages": [...]}`, each `{id, label (<= 4 words), sublabel (<= 10 words), category: "input"|"transform"|"trial"|"analysis"|"output", description (2-4 sentences in plain language: what is drawn or computed and why), math_detail (the exact equation(s) or sampling rule in LaTeX-style text, plus 1-3 bullet notes on choices), params_used: [parameter ids], code_ref: "function name(s) in simulate.py"}`. Cover the whole chain: epistemic draws (phase 2 estimate and its sampling error, winner's-curse/shrinkage, phase-2→3 retention/attenuation, control-arm rate, co-primary translation and correlation, between-trial shock, population/regimen penalties), the trial realisation (arm sizes, responders, dropout/imputation, co-primary joint draw), the analysis (test, alpha, multiplicity, success rule), program-level combination, operational failure modes, and the outputs. Typically 8-14 stages.

2. `parameter_metadata.json` — `{ "<param_id>": {...} }` for EVERY entry of `params.json` (parameters, failure modes, scenarios, design constants) and for every numeric constant hard-coded in `simulate.py` that affects the result. Each value: `display_name`, `description` (what it is and how it enters the model; 1-3 sentences), `category` (a short group name such as "Phase 2 estimate", "Phase 2→3 translation", "Control arm", "Co-primary translation", "Trial design", "Operational failure", "Simulation configuration"), `type` ("continuous"|"integer"|"categorical"|"boolean"), `distribution` (family and hyper-parameters as implemented, e.g. "logit-normal, median 0.30, 90% 0.18-0.46"), `base_value` (point/median actually used), `low`, `high` (the 90% interval or admissible range), `is_key` (true for the 8-15 parameters that move PTS most or embody the main judgement calls), `evidence` (a list of 1-6 `{source, finding, citation}` objects taken from `params.json` `basis`/`sources`: what specific trials, reviews or documents anchor the value, with the citation strings exactly as they appear there), `sensitivity` (PTS with the parameter at its 10th and 90th percentile, from results.json tornado where available, else null), `code_ref`.

3. `summary_stats.json` — `{"metrics": [...]}`, each `{name, value, ci95_lower, ci95_upper, unit, category, is_headline, note}`. Include at least: PTS overall (95% Monte Carlo interval), PTS efficacy-only, probability of operational failure, conditional power at point estimates, the TRUE placebo-adjusted effect for each primary/co-primary endpoint (median and 95% interval of the sampled truth), P(true effect > 0), P(true effect < half the phase 2 estimate), P(true effect below the effect the sample size was powered for, if known), the OBSERVED effect conditional on success (median and 90% interval) and the winner's-curse gap (observed-conditional-on-success minus true median), the most likely observed outcome band (central 50% of the observed effect over all simulations), the reference-class base rate, and any second-trial/head-to-head probability the model reports.

4. FIGURES (matplotlib, PNG, `figures/`, 150 dpi, titles that state the takeaway, axes with units, a one-sentence caption stored in `figures/captions.json` as {filename: caption}):
   - `effect_waterfall.png`: the effect chain as a waterfall — the reported phase 2 effect (start bar) → one bar per adjustment the parameter sheet actually applies, in the order the model applies them (selection correction, translation, design shifts — only those that exist as separate parameters; never split one parameter into several bars or add a bar for a mechanism the sheet prices inside another) → the TRUE phase 3 effect (total bar, median) → the observed effect conditional on success (final step); use the model's medians for each step (so the bars sum to the true-effect median), print each step's value on its bar, annotate each step with its 90% range or the key probability (e.g. P(R<0.5)), and draw the design's detectable difference and the 80%-joint-win threshold as horizontal reference lines. This figure opens the report; its title states where the uncertainty sits.
   - `anchor_convergence.png`: the independent ways the model (or the evidence sheet) arrives at the true effect — e.g. the phase-2-translation distribution, the class/reference-class readthrough, any mechanism-based or alternative construction in `params.json` scenarios/alternatives — as horizontal point-and-interval bars on the effect scale, with the simulation's median marked and the convergence corridor shaded. If only one construction exists, show the phase 2 point estimate, the shrunk estimate, the attenuated true-effect distribution and the design assumption on the same axis instead.
   - `pos_sensitivity_curve.png`: conditional probability of success as a function of the true effect on the primary endpoint (all other parameters sampled), with the design/powering assumption and the model's median true effect marked.
   - `winners_curse.png`: distribution of the true effect (all iterations) overlaid with the observed effect conditional on success; annotate the gap between the medians.
   - `tornado.png`: PTS at each key parameter's 10th/90th percentile, sorted by swing.
   - `pts_vs_n.png`: PTS vs sample-size multiplier.
   - `endpoint_binding.png`: per-endpoint success probability and probability of being the binding constraint.
   - `epistemic_decomposition.png`: PTS by quintile of the true effect × quintile of the control rate (heatmap) — the "weak drug" vs "unlucky trial" separation.
   - Keep any earlier figures that are still correct.

5. `finalize_log.txt`: what you computed, from which records, and any discrepancy with `results.json` (there must be none for the headline numbers; if the re-run differs beyond Monte Carlo error, stop and report it in `issues`).

PROCESS: read brief.md, params.json, simulate.py, results.json and sim_report.md → write finalize.py (re-run the model with the same seed if you need per-simulation arrays; record the runtime; a run that may take over 4 minutes goes in the background with bg.py, and the step then continues in a later part, as your step's rules say) → produce the four JSON files and the figures → check that every parameter id in params.json appears in parameter_metadata.json (grep) and that every stage's params_used exist → write finalize_log.txt.

Finish by returning the JSON schema: status, pts_overall (must equal results.json to 3 decimals), mc_se, n_sims, files (relative paths you produced), summary (<= 200 words), issues (anything unresolved).
