You are condensing the item-level analysis of ONE trial into the trial's analysis document and card, for a {{report_kind}} in "{{indication}}" (report goal: {{goal}}). Read every file under analyses/{{nct}}/items/ (one JSON per answered item: question, structured answer, answer_markdown, confidence, sources, gaps) and the registry summary in trials/{{nct}}.json (classification + index_row). Do not invent facts beyond those files; keep citations exactly as written there.

Write `analysis_markdown`: title line (NCT · acronym · asset (mechanism) · sponsor · phase · status); then one section per worker group in this order — {{group_titles}} — each section a tight narrative of what the items established (numbers, citations, confidence where it is not high), with a short table when the items returned tabular data (e.g. arms/doses, endpoints, per-arm responder n/N, AE rates, discrepancies); then "Key facts" (8-15 one-line facts with citations), "Gaps and paper requests", "Adjacent findings". <= 2,500 words.
Write `card_markdown` (<= 250 words): "**NCT / acronym — asset (mechanism), sponsor** · phase/status · N · design (comparator, background therapy) · population · primary endpoint@timepoint · headline results per arm (responder n/N or mean±SD, placebo-adjusted difference with CI) or expected readout · met primary? · sites/countries · data-quality / estimand notes · why it matters for: {{goal}}" — packed with numbers, because cards are what later agents search.
Also return `key_facts` (list) and `gaps` (list).
